# Keswick Drives - PASSED (2025)

Variable-frequency drive OEM, $28M rev. Passed at IC.

Why: 38% revenue from one automotive customer, contract up for renewal in 11mo.
Management couldn't explain renewal probability above "we think it's fine."

Lesson: customer concentration >30% with near-term renewal = automatic HOLD
until renewal clears, regardless of multiple.
