# Tessaro Controls - CLOSED (2024)

Mid-market PLC/SCADA vendor, $42M rev. Acquired at 8.9x EV/EBITDA.

What worked: founder stayed 18mo, channel overlap with platform was real,
cross-sell hit 140% of plan in Y1.

Lesson: when management retention is contractually locked AND channel overlap is
provable in diligence, lean PURSUE even at top-of-range multiple.
